---
name: eli5
description: Explain a topic like I'm a 5 year old. Use when the user types /eli5 <topic> or asks for a dead-simple picture explainer of how something works.
---

# eli5

Explain like I'm someone who knows nothing about this topic, using a HTML artifact with big pictures and few words.

Topic: $ARGUMENTS
